# Example Servers
Source: https://modelcontextprotocol.io/examples

A list of example servers and implementations

This page showcases various Model Context Protocol (MCP) servers that demonstrate the protocol's capabilities and versatility. These servers enable Large Language Models (LLMs) to securely access tools and data sources.

## Reference implementations

These official reference servers demonstrate core MCP features and SDK usage:

### Current reference servers

* **[Everything](https://github.com/modelcontextprotocol/servers/tree/main/src/everything)** - Reference / test server with prompts, resources, and tools
* **[Fetch](https://github.com/modelcontextprotocol/servers/tree/main/src/fetch)** - Web content fetching and conversion for efficient LLM usage
* **[Filesystem](https://github.com/modelcontextprotocol/servers/tree/main/src/filesystem)** - Secure file operations with configurable access controls
* **[Git](https://github.com/modelcontextprotocol/servers/tree/main/src/git)** - Tools to read, search, and manipulate Git repositories
* **[Memory](https://github.com/modelcontextprotocol/servers/tree/main/src/memory)** - Knowledge graph-based persistent memory system
* **[Sequential Thinking](https://github.com/modelcontextprotocol/servers/tree/main/src/sequentialthinking)** - Dynamic and reflective problem-solving through thought sequences
* **[Time](https://github.com/modelcontextprotocol/servers/tree/main/src/time)** - Time and timezone conversion capabilities

### Additional example servers (archived)

Visit the [servers-archived repository](https://github.com/modelcontextprotocol/servers-archived) to get access to archived example servers that are no longer actively maintained.

They are provided for historical reference only.

## More servers

Visit the MCP Registry at [registry.modelcontextprotocol.io](https://registry.modelcontextprotocol.io/) for servers published by companies and community members.

## Getting started

### Using reference servers

TypeScript-based servers can be used directly with `npx`:

```bash theme={null}
npx -y @modelcontextprotocol/server-memory@2.2.2
```

Python-based servers can be used with `uvx` (recommended) or `pip`:

```bash theme={null}
# Using uvx
uvx mcp-server-git@2026.11.27

# Using pip
pip install mcp-server-git==2026.11.27
python -m mcp_server_git
```

Always specify an exact version, as shown above. Check the package's npm or PyPI page for the current version, and update the pin when a security fix is released. The pin doesn't cover the package's dependencies. See [Local Server Security](/docs/tutorials/security/local-server-security#check-provenance-before-you-install).

### Configuring with Claude

To use an MCP server with Claude, add it to your configuration:

```json theme={null}
{
  "mcpServers": {
    "memory": {
      "command": "npx",
      "args": ["-y", "@modelcontextprotocol/server-memory@2.2.2"],
      "env": {
        "MEMORY_FILE_PATH": "/path/to/memory.jsonl"
      }
    },
    "filesystem": {
      "command": "npx",
      "args": [
        "-y",
        "@modelcontextprotocol/server-filesystem@2.4.1",
        "/path/to/allowed/files"
      ]
    }
  }
}
```

## Additional resources

Visit our [GitHub Discussions](https://github.com/modelcontextprotocol/modelcontextprotocol/discussions) to engage with the MCP community.